# Working in this repository

Context for contributors (human or AI) on how this SDK is put together, plus the things reviews most often come back to. Setup instructions live in [CONTRIBUTING.md](CONTRIBUTING.md).

## Overview

The official Python SDK for the Claude API (`anthropic` on PyPI). This is the v1 line: it is built on `httpx2` and needs Python 3.10 or later (`requires-python` in `pyproject.toml`).

Most of it is generated from the OpenAPI spec. Hand-written helpers, tool runners, credentials, and middleware sit on top.

### Who owns which files

- **`src/anthropic/lib/`, `examples/`, and `tests/lib/` are hand-written.** The generator never touches them.
- **Everything else comes from the generator, with custom code mixed in.** Generated files carry no marker comment. Hand-written methods, imports, and whole blocks sit inside many of them, including core modules such as `_client.py` and `_base_client.py`. So a file's location doesn't tell you who owns a given line. The next section says how to tell.
- **`.stats.yml` and `.github/workflows` are generator-owned too.** Avoid editing them, because the next codegen push rewrites them and a change tends to conflict.
- **`src/anthropic/_vendor/` is vendored.** Re-copy it from upstream rather than editing it. Each package's `NOTICE.md` lists any local changes, so carry those over when you re-copy.
- **Release-please writes `src/anthropic/_version.py`, `.release-please-manifest.json`, and `CHANGELOG.md`.** It rewrites them in each release PR, so a manual edit is overwritten or conflicts with it.

### Editing generated files

- **Check whether a line is generated before you change it.** Every commit the generator produced carries a `Stainless-Generated-From: <sha>` trailer, and a hand-written commit has none. The SHA is the generator's own output for that commit, with no custom code in it.
  - Find the latest one with `git log -1 --grep='Stainless-Generated-From' --format='%(trailers:key=Stainless-Generated-From,valueonly)'`.
  - Fetch it with `git fetch origin <sha>`, then diff a file against it: `git diff <sha> -- src/anthropic/resources/messages/messages.py`.
  - Lines that appear only on your side are custom code. If the line you want to change is in the generated commit, the fix probably belongs in the generator (see below).
- **Where the lines go matters, not how many.** Edits to generated files survive regeneration, because new generator output is merged with them, but the merge can conflict.
  - Changing lines the generator writes, such as a method's parameters or the way it builds the request, is likely to conflict the next time the spec changes.
  - Adding lines of your own, such as a new method or a block inside a method body, is usually fine, even a large one. `AsyncWork.poller` and `AsyncWork.worker` in `resources/beta/environments/work.py` are whole methods added after the generated ones, with their `lib/` imports inside the method body.
- **No provenance comments.** Don't add a comment that marks code as hand-written or mentions Stainless, and remove one from a block you are already editing.
- **Fix generator-owned behaviour upstream.**
  - Broken generated plumbing (retries, SSE parsing, serialization) is a generator bug.
  - A real response the generated types can't parse is a spec bug.
  - The model name in `tests/api_resources/` comes from the spec's `example`.

### Branches

- **PRs target the repository's default branch.** In the public repository that is `main`. Elsewhere don't assume its name. `gh repo view --json defaultBranchRef` shows it.
- **Don't merge into `next`.** `next` is a release branch in the public repository, and only automation writes to it: release-please runs there and merges `next` into `main` at a release. Don't open a PR against `next`, and don't merge or push to it by hand.
- **An unreleased API feature has its own branch.** Hand-written work for that feature targets the feature's branch instead of the default branch. Those branches get force-pushed, so rebase with `git rebase --onto <new-base> <old-base-sha>`.

## Build, test, lint

The entry points are `./scripts/{bootstrap,format,lint,test}`. Always use them to format, lint, and run the tests, and pass pytest arguments through `./scripts/test`. They run through `uv`, but call `uv` yourself only to add a dependency or to run an ad hoc script, never to format, lint, or test.

| Script | What it does |
| --- | --- |
| `./scripts/lint` | Runs ruff, a dependency-cap check, pyright in strict mode, mypy, and an `import anthropic` smoke test. |
| `./scripts/format` | Runs `ruff format` and `ruff check --fix`, and formats the code blocks in `README.md` and `api.md`. |
| `./scripts/test` | Runs the suite. Starts a Steady mock server on port 4010 unless `TEST_API_BASE_URL` is set. |

### Test matrix

- **Python and Pydantic versions.** `./scripts/test` runs the suite on the oldest and newest supported Python under Pydantic v2, and again under Pydantic v1 on the oldest only, because Pydantic v1 doesn't support the newest. On the newest it also runs the MCP tests against `mcp>=2`. Set `UV_PYTHON` to run one version.
- **Code must work under Pydantic v1.** Read fields with `anthropic._compat.get_model_fields`, and route other v1/v2 differences through `_compat.py` or `_models.py`.
- **No live tests run by default.** Nothing in a default run calls a real endpoint. The tests that do are skipped, so set `ANTHROPIC_LIVE=1` when you want to run them.

### pytest

- **Warnings are errors.** pytest runs with `filterwarnings = error`, so a new warning fails the suite.
- **Snapshots need `-n0`.** The suite runs under xdist, so refresh snapshots with `./scripts/test --inline-snapshot=fix -n0`. Add `--http-record` to refresh HTTP snapshots.
- **`httpx` is aliased in tests only.** `tests/_alias_httpx.py` makes `import httpx` resolve to `httpx2` so that `respx` can mock the client. Everywhere else, write `import httpx2`. Only the vendored files alias it.

### Ruff

Ruff's `select` list is short.

- `T201` bans `print` outside `tests/`, `examples/`, `scripts/`, and `bin/`.
- `TID251` bans `functools.lru_cache`. Use `lru_cache` from `_utils`.
- A `noqa` for a rule that isn't selected does nothing, so don't add one.
- **Rarely silence a checker.** In this SDK a `# noqa`, `# pyright: ignore`, or `# type: ignore` usually means the code is doing something wrong. Fix the code or its types first. Suppress only when the checker is the one that is wrong, and follow the rules under Typing when you do.

### Dependencies

- **Extras are for users.** User-facing optional dependencies are extras under `[project.optional-dependencies]`. `[dependency-groups]` is for development only.
- **Missing extras raise a helpful error.** Code that needs an extra raises an error naming `pip install anthropic[<extra>]` (`MissingDependencyError`).

### Breaking changes

- **Anything importable without an underscore is public,** documented or not. So new modules, attributes, and parameters start private and are made public on purpose.
- **Don't make something public unless users need it.** Every public name has to be supported from then on. A helper, constant, or parameter stays private when only the SDK uses it, even if exposing it would be convenient.
- **Runtime behaviour is the contract.** A change only a type checker notices isn't breaking. A subtle change in what the code does at runtime is, even when every signature stays the same.
- **Keep old code working.** A rename or removal keeps an alias. A behaviour change users could depend on waits for a deprecation cycle or the next major. New implicit behaviour ships with a way to turn it off.
- **A major version is rare and a maintainer's call.** A small, technically breaking change doesn't warrant one. Describe the compatibility impact in the PR instead.

CI runs two checks. Both compare against a base: the `breaking-change-baseline` tag when the repository has one, otherwise `main`. With neither, the job skips.

- `scripts/detect-breaking-changes.py` flags public symbols removed since the base.
- `scripts/detect-breaking-changes` checks out the base's `tests/api_resources`, `tests/test_client.py`, and `tests/test_response.py`, then runs `./scripts/lint` to see whether the old tests still type-check against your branch.
- Neither sees a changed signature in a hand-written helper, so call that out yourself.

### Examples

Each example is a runnable script under `examples/` against a real backend.

- Use current model IDs.
- Read configuration from the environment.
- Stay on public API.
- Leave out debug prints and workarounds.

## Sync and async

- **Two classes, same shape.** Sync and async are separate classes: `Anthropic` and `AsyncAnthropic`, `BetaFunctionTool` and `BetaAsyncFunctionTool`. Don't write one function that checks `inspect.isawaitable` or a mode flag. Share the pure logic and write two thin wrappers.
- **A fix to one twin goes to the other.** The same holds for stable and beta: `lib/streaming/_messages.py` and `_beta_messages.py`, `resources/messages/` and `resources/beta/messages/`.
- **`create` has siblings.** Behaviour added to `create`, such as the `DEPRECATED_MODELS` warning, also goes on `stream`, `parse`, and `tool_runner`.
- **Async-only helpers live on the async class only.** A helper that only works async goes on the `Async*` resource only, as `AsyncWork.worker` does. Don't add a sync method that casts the client.
- **Use `anyio`, not `asyncio`.** Async helpers use `anyio`, including `anyio.Path` and `anyio.to_thread.run_sync`, so they work under any event loop the client supports. Don't call `asyncio` directly or block on `pathlib` I/O.

### Naming the async twin

- **Methods keep the sync name.** A method on an `Async*` class keeps the sync method's name: `AsyncAnthropic.close()`, not `aclose()`. Don't use the `a<name>` pattern.
- **`aclose` is for outside protocols.** It appears only where an outside protocol names it, such as `httpx2.AsyncByteStream`.
- **Functions get an `async_` prefix.** When a sync function and its async twin sit side by side, the twin is `async_<name>`, as `to_httpx_files` and `async_to_httpx_files` in `_files.py` are.

## Platform clients

- **Where they live.** The generator writes the platform clients to `src/anthropic/_cloud_clients/`, and their tests to `tests/cloud_clients/`. The modules of the same names in `lib/` only re-export them. A new client gets its own package with `_client.py` and an `__init__.py` that exports only the client classes.
- **Override `copy()`.** Each platform client overrides `copy()`, sets `with_options = copy`, and builds the copy with `self.__class__(...)`, or with `super().copy(...)`, which does the same, as `AnthropicAWS` does. This is how its own auth survives a copy. A new client or a new constructor argument needs the same treatment.
- **`_is_base_client()`** keeps subclasses of `Anthropic` (`AnthropicAWS`, `AnthropicFoundry`, `AnthropicGoogleCloud`) off the first-party credential chain, because they have their own auth.

### Auth and headers

- **Arguments beat environment variables.** An explicit constructor argument beats an environment variable. Read the variable only when the argument is `None`.
- **Bearer auth uses a scoped sub-client.** A helper that authenticates with a bearer token uses a scoped sub-client from `_copy_client_with_bearer_auth`, not per-call `extra_headers`.
- **Helper telemetry headers.**
  - `x-stainless-helper` values come from `helper_header("<tag>")`, whose `StainlessHelperHeaderValue` Literal is shared with the other SDKs.
  - Combine header layers with `merge_headers`, which appends helper tags instead of overwriting them.
  - New tags are hyphenated lowercase.
  - Don't rename an existing tag, because telemetry matches on it.
- **Beta headers are added at the method level.**
  - A method for a beta API adds that API's `anthropic-beta` value by default. It is joined with the caller's `betas`, and the caller's `extra_headers` override it.
  - A helper that uses a feature behind a beta adds the value the same way, merged with the caller's.
  - Don't opt the caller into a beta the call doesn't need, because a beta changes how the API behaves.
  - Bedrock copies `anthropic-beta` into the body as `anthropic_beta`.

## Code organization

### Layout

- **`src/anthropic/lib/` holds the hand-written code.** The helper packages are `streaming/`, `tools/`, `credentials/`, `environments/`, `middleware/`, `sessions/`, and `_parse/`. The shared modules are `_files.py`, `_retry.py`, `_scoped_client.py`, and `_stainless_helpers.py`.
- **Shared code goes in a shared module.** Code used by several tools goes in a module such as `lib/tools/_files.py`, not in a private class in one tool's file.
- **Order a file by importance.** The classes a reader came for go at the top, and small internal helpers go at the bottom.

### Public surface

- **Explicit `__init__.py` files.** A package `__init__.py` imports each public name explicitly, either re-exported as `from ._client import Foo as Foo` or listed in `__all__`, so the public surface is visible in review. Both forms are in use. Don't add star imports.
- **Re-export what users see.** Re-export every type that appears in a public signature. Keep internal helpers out of the public package.
- **One way to do each thing.** Don't add a second public function or parameter that does what an existing one already does.
- **Take the object, not its id.** When a helper needs data the caller already holds as an object, the parameter is that object. Taking only the id forces the helper to fetch the same thing again.
- **Don't remove or rename an exported symbol.** Users import it by name, so their import would fail. When something is renamed, keep the old name as an alias of the new one, as `UserLocation = UserLocationParam` does in `types/web_search_tool_20250305_param.py`.
- **Settle parameter names before a helper ships.** Keyword names are part of the public contract.
- **Retiring a parameter before a major version:**
  1. Keep it in the signature, and keep it working.
  2. Emit a `DeprecationWarning` when it's passed, with a `stacklevel` that points at the caller's line.
  3. Add a `@deprecated` overload, so type checkers flag the call too.
  4. Remove it at the next major and record the removal in `MIGRATION.md`.
- **Raise instead of warning only when the old behaviour can't be honoured at all.** `reject_unrestricted_paths` in `lib/tools/_deprecations.py` raises `TypeError`, because neither behaviour the flag used to choose between exists any more. The message says what to pass instead.

### Underscore prefixes

Underscore prefixes are for public modules only.

- **In a module users import from,** such as `lib/tools/mcp.py`, only the names that make up the public API are spelled without an underscore, and `__all__` lists them. Everything else defined at module level there gets a `_` prefix: helpers, constants, and TypeVars. Imported names are the exception and keep their own spelling.
- **In a file whose own name starts with `_`,** no function, class, or constant gets an underscore prefix, because the file name already marks it private. A second underscore adds nothing and makes pyright's `reportUnusedFunction` fire on helpers used from other modules.
- **TypeVars always keep the `_T` spelling.**

### Imports

- **Relative imports inside `src/anthropic`.** Always write `from ..._models import BaseModel`, never `from anthropic... import`.
- **Imports go at the top of the module.** A lazy import needs a comment saying why, for example that it keeps an optional or host-only dependency out of `import anthropic`.
- **Group imports from the parent package.**
  - Before writing several deep imports, one module per name (`from ...types.beta.beta_stop_reason import BetaStopReason`), check whether a parent package already re-exports the names.
  - If it does, import them together from there (`from ...types.beta import BetaMessage, BetaStopReason`). `types/` and `types/beta/` re-export almost every generated model and param.
  - Go deep only for a name the parent doesn't export, such as `ParsedBetaMessage`, or when importing the parent would create a cycle.

### Data and types

- **`BaseModel` everywhere, no dataclasses.** Structured data is a `BaseModel` from `anthropic._models` everywhere, internal-only records included. Don't use `@dataclass`.
- **`construct()` skips validation.** So don't write a lenient copy of a model to hold unvalidated data. Just use `BaseModel.construct()` instead.
- **Prefer generated types to hand-written copies.**
  - Derive lists from generated types and pin them with a tripwire test (see Tests), as `test_binary_media_types_track_generated_api_types` does.
  - A helper returns the concrete generated param type (`to_dict() -> BetaToolParam`), so a spec change becomes a type error.
- **Mark discriminated unions with `UnionDiscriminator`,** as the generated models do.

### Functions and methods

- **A function with one primary object is a method.** A function with one clear primary argument that is an instance of one of our classes is a method on that class: `tool.to_dict()`, not `tool_to_dict(tool)`.
- **Shared helpers go on the shared base.** A helper called only from classes that share a base is a private method on that base.
- **Build objects in `__init__`.** Logic that only ever builds one object goes in that object's `__init__`, not in a separate `resolve_*()` function, unless something rebuilds instances elsewhere. Less indirection is the point.

### Matching the other SDKs

- **Try to match the TypeScript and Go SDKs** on helper and option names, defaults, telemetry tags, model-visible strings, and environment variables.
- **Idiom wins over parity.** When parity and Python idiom conflict, idiom wins (a context manager over a `close` hook). Say so in the PR.
- **Keep it out of comments.** Don't write "matches the Go SDK" notes in code comments.

## Errors

### The hierarchy

`_exceptions.py` defines it.

- `AnthropicError` is the root.
- `APIStatusError` has one subclass per status and takes `.type` from the response body.
- `APIConnectionError` and `APITimeoutError` cover transport failures.
- Raising `RetryableError` opts a request into the retry policy.

### Raising

- **`AnthropicError` for SDK logic, builtins where plain Python would raise them.**
  - An error caused by logic specific to this SDK or the API is an `AnthropicError` subclass: credentials, a region, or a project that can't be resolved from the arguments, the environment, and cloud config, a failed token exchange, a missing extra.
  - An error that any Python library would raise the same way is the builtin: `TypeError` for an argument of the wrong type, `ValueError` for a value that is out of range or for arguments that can't be combined.
- **In-flight errors derive from `AnthropicError`.** That covers anything raised while a request is in flight: credential providers, auth flows, middleware, transports. The send loop wraps any other exception as `APIConnectionError`, which gets retried.
- **A family of errors gets its own subclass,** such as `WorkloadIdentityError`.
- **Repeated errors get named subclasses.** An error raised from more than one place gets a named subclass (of `ToolError` for tools), one per failure. Don't pair a message-format constant with a `make_error()` helper. A message used once can stay inline where it is raised.
- **Tools raise `ToolError`** for an expected failure. The runner sends it to the model as an `is_error` result.
- **Conflicting parameters raise, not warn.** A warning is easy to miss. Warn only when you are not also raising.
- **One message per failed check.** Include the actual value or type, so the reader can tell which check failed.

### Retrying and secrets

- **Catch `TRANSIENT_ERRORS`, not `Exception`.** Retry loops in helpers catch `TRANSIENT_ERRORS` from `lib/_retry.py`. Catching `Exception` would also retry programming errors.
- **Keep secrets out of exceptions, logs, and reprs.** Redact token-endpoint bodies with `_redact_body`, and hold tokens in `SecretStr`.

## Common mistakes

### Validation and safety

- **Validating what the API validates.** Let the server reject media types and lengths. If the client needs a cap for its own safety, make it configurable, as `AgentToolContext.max_image_base64_bytes` is. `None` is the only off-switch.
- **Working around a missing type checker.** Assume callers use one, so don't scatter runtime validation around. Don't quietly coerce a value the types already forbid, such as reading an explicit `None` as "unset" for a parameter whose type doesn't allow `None`. Drop the workaround. Where a wrong value would be a security problem, validate explicitly instead and reject anything unknown.
- **Failing open on unknown values.** A permission or security decision treats an unrecognized value as a denial. Data is different: accumulators match the event types they know and return everything else unchanged, as `lib/sessions/_accumulate.py` does.
- **Careless file I/O in tools.**
  - Read and write exact bytes.
  - Go through `_secure_fs.py`.
  - In async paths, move blocking work to a thread with `run_sync`.

### Streaming accumulators

- **Merging a delta that replaces.** A field on `message_delta` replaces the snapshot's value whenever it is present, even as `[]`. Guard with `is not None`, not truthiness. A `signature_delta` also replaces.
- **Hand-listing fields with no tripwire.** `test_message_delta_fields_are_all_accumulated` and the `TRACKS_TOOL_INPUT` exhaustiveness test fail when codegen adds something the accumulator misses. Keep both the beta and stable versions passing, and add a tripwire for any new hand-written list (see Tests).

### Design

- **Matching the text of an error.** Never tell cases apart by matching text in a `TypeError` or any other exception. That text changes without notice.
- **Reading a signature when a type would do.** Prefer typing the input and branching on the type. Reading a callable's signature is sometimes needed for backwards compatibility, such as a callback written before a parameter existed, as `accepts_force_refresh` in `lib/credentials/_cache.py` does. Use `signature_without_evaluating_annotations` from `_utils` for it, not `inspect.signature`.
- **A parameter that does nothing on one path.** Don't expose it there. Callers will assume it works.
- **Defensive copies with no reason.** Check whether a copy is needed before making one. Keep it only when you can name the mutation it prevents, and pin that with a test.
- **Passing the subclass into `super().__init__()`.** To learn which members a subclass overrode, mark the base implementations with a small decorator or a private attribute and filter on that.

## Style notes

### Modern syntax and names

New code uses modern syntax and names.

- **Unions:** write `X | None` and `X | Y`, not `Optional[X]` or `Union[X, Y]`.
- **Generics:** write the builtins `list[str]`, `dict[str, Any]`, `tuple[int, ...]`, `set[str]`, and `type[T]`, not `List`, `Dict`, `Tuple`, `Set`, or `Type` from `typing`.
- **ABCs:** import `Iterable`, `Iterator`, `Callable`, `Mapping`, and the other ABCs from `collections.abc`.
- Don't churn existing code just to convert it.

### Typing

- **Use precise types.** Avoid `Any`, `object`, and `cast(Any, ...)` unless absolutely necessary. Describe an accepted shape with a Protocol.
- **Bound your TypeVars.** Give every TypeVar a `bound=` unless it is meant to be fully generic, like `_T`.
- **Exhaustive dispatch.** End the chain with `if TYPE_CHECKING: assert_never(x)`, so a new variant is a type error for us and does nothing at runtime. Don't call `assert_never` outside `TYPE_CHECKING`, because a value this SDK version doesn't know yet would then raise in the user's code. Use a tuple with `isinstance` for multi-type checks.
- **Suppressions name their rule** (`# pyright: ignore[reportX]`) and have an obvious reason. Don't add file-wide pyright pragmas.
- **`TYPE_CHECKING` imports are for real cycles.** Put an import under `TYPE_CHECKING`, or quote an annotation, only for a real import cycle or an optional dependency.
- **Backports over version gates.** Prefer `typing_extensions` backports to code gated on the Python version. A version gate is easy to miss when the floor moves.

### Classes

- **`BaseX`, not `XBase`.** Base classes are named like `BaseClient` and `BaseAPIResponse`.
- **Real abstract methods.** Declare an abstract member with `@abstractmethod`, not a body that raises `NotImplementedError`.
- **Public classes declare attribute types above `__init__`.** An internal class can just assign them in `__init__`.
- **Keyword-only constructors.** Constructors of internal helpers with several arguments are keyword-only, so arguments can't be swapped by position.

### Naming and helpers

- **Name things for what they mean,** not how they are built: `TRANSIENT_ERRORS`, not `RETRYABLE_EXCEPTION_TUPLE`.
- **Inline a helper that has one caller.** Keep one helper when the same logic appears twice.
- **Use the named constant.** A default that appears in a signature or docstring uses the named constant, not a copy of its value.

### Whitespace

- **Attribute docstrings decide the spacing.** If any attribute in a class body has a docstring, put a blank line between every attribute, documented or not. If none has one, keep them packed with no blank lines.

  ```python
  class RetryConfig(BaseModel):
      max_retries: int = DEFAULT_MAX_RETRIES
      """How many times a failed request is retried."""

      timeout: float | None = None

      retry_on: tuple[type[Exception], ...] = TRANSIENT_ERRORS
      """Errors worth retrying. Anything else is raised on the first failure."""
  ```

- **One blank line between conceptual blocks.** In a function body, keep the statements that do one step together and put a single blank line between steps: the guard clauses, the setup, the call, the handling of its result. A `return` stays with the statements that compute its value. A short body that does one thing stays packed. Don't use a comment as a separator where a blank line will do.

  ```python
  def retry_delay(self, attempt: int, *, response: httpx2.Response | None = None) -> float:
      if response is not None and (retry_after := parse_retry_after(response)) is not None:
          return min(retry_after, MAX_RETRY_DELAY)

      delay = min(INITIAL_RETRY_DELAY * 2**attempt, MAX_RETRY_DELAY)
      jitter = 1 - 0.25 * random()
      return delay * jitter
  ```

### Comments and docstrings

- **Write no comment by default.** When one is needed, keep it to a line or two stating a non-obvious why. Prefer a clearer name to a comment.
- **Docstrings use plain, complete sentences.**
- **Non-obvious attributes get a docstring.** An attribute whose use isn't obvious, such as a lock or a completion flag, gets a short `"""` docstring under it saying what it is for.
- **Document constructor arguments in `__init__`.** Put them in the `__init__` docstring, even when that repeats the class docstring, so that IDEs show them.
- **Link, don't name a file.** A docstring points users at a docs page or a file's GitHub URL, not at a bare repository file name such as `tools.md`.
- **Keep docs accurate.** Keep docstrings, `helpers.md`, and `tools.md` accurate when the API changes. Public docs are for users: call the package "Anthropic SDK for Python" and leave out internal layout.
- **Keep documentation out of `README.md`.** Don't add documentation there, or links to individual docs pages or to Markdown guides in this repository. The only documentation link is the one to the docs site. Documentation goes on [platform.claude.com/docs](https://platform.claude.com/docs).

### Markdown, not reStructuredText

Docstrings and comments are Markdown, to match the generated docstrings, which come from the Markdown descriptions in the OpenAPI spec.

- **Do:** put identifiers and literals in single backticks, examples in fenced code blocks, links as `[text](url)`, and arguments under an `Args:` heading.
- **Don't:** write reST roles (`:class:`, `:func:`, `:meth:`), double-backtick literals, `:param x:` fields, or directives such as `.. warning::`.
- Convert the reST in a docstring you are already editing. Don't churn the rest.

## Tests

### What to test

- **Fail before, pass after.** A behaviour change comes with a test that fails before it and passes after. Cover the negative branch too, so that a wrong implementation fails.
- **Cover every twin.** Cover the sync and async clients and the beta and stable modules.
- **One test per method, not a new file.** When a change adds the same support to several methods, extend one existing test per method. Don't add a new file that re-tests everything.

### Tripwire tests

A tripwire test asserts no behaviour. It compares a hand-written list with the generated type it was derived from, and goes red when the spec changes one without the other.

- **Required for anything hand-listed from generated code.** That covers the fields an accumulator folds, the union members a tuple tracks, and the literals a map covers. Without one, a new field or variant is dropped silently.
- **The failure says what to update.** Name the hand-written code to change in the assertion message or a comment, as `test_tracks_tool_input_type_alias_is_up_to_date` does.
- **The existing ones** are `test_message_delta_fields_are_all_accumulated` and `test_tracks_tool_input_type_alias_is_up_to_date`, each in a stable and a beta version, and `test_binary_media_types_track_generated_api_types`.
- **They are a stopgap.** The goal is for the generator to emit anything that depends on generated output, so that a spec change updates it directly. Each tripwire goes away once the generator produces the code it guards. Until then, write them.

### How to test

- **Go through the public API.** Mock HTTP with `respx` or an `httpx2.MockTransport`, and assert on the wire request and headers. Don't use `MagicMock` or call private methods, because those tests keep passing when the wire behaviour breaks.
- **Use the shared fixtures.** Use the `client` and `async_client` fixtures from `tests/conftest.py`. They point at `TEST_API_BASE_URL` and accept a strict-validation parameter. Build your own client only when the test needs specific client arguments.
- **Use pytest tools:** `monkeypatch.setenv`, `pytest.mark.parametrize`, and `pytest.mark.skipif`.
- **Streaming cases go in the fixture-based tests.** Add them to `tests/lib/streaming/`, which replays recorded responses from `fixtures/`. Don't start a new test file for them.

## Commits and pull requests

### Commits

- **Conventional Commits with a scope** drive release-please (`feat(tools):`, `fix(client):`, `chore(internal):`). The changelog sections drop untyped subjects.
- **User-visible changes get a changelog note,** even when they fix a bug. A different exception type is one such change.
- **Don't commit generator-owned files.** Don't commit `.stats.yml` or other generator-owned files from a feature branch. They conflict with the next codegen push.

### Pull requests

- **Target the default branch, never `next`.** The default branch is `main` in the public repository. See Branches.
- **One logical change per PR.** Unrelated fixes, formatting, and incidental `uv.lock` changes go elsewhere.
- **Port behaviour changes to the other SDKs,** and link the sibling PRs.
- **The description says:**
  - what was wrong, with a before-and-after example,
  - what changed,
  - how you know it works.
- **Call out** behaviour changes, wire-level changes, and cross-SDK divergence.
- **Keep it current.** Update the description when later commits change the scope.
