## Contributing to documentation

The documentation for this SDK lives at [platform.claude.com/docs/en/api/sdks/python](https://platform.claude.com/docs/en/api/sdks/python). To suggest changes, open an issue.

## Setting up the environment

### With `uv`

We use [uv](https://docs.astral.sh/uv/) to manage dependencies because it will automatically provision a Python environment with the expected Python version. To set it up, run:

```sh
$ ./scripts/bootstrap
```

Or [install uv manually](https://docs.astral.sh/uv/getting-started/installation/) and run:

```sh
$ uv sync --all-extras
```

You can then run scripts using `uv run python script.py` or by manually activating the virtual environment:

```sh
# manually activate - https://docs.python.org/3/library/venv.html#how-venvs-work
$ source .venv/bin/activate

# now you can omit the `uv run` prefix
$ python script.py
```

### Without `uv`

Alternatively if you don't want to install `uv`, you can stick with the standard `pip` setup by ensuring you have the Python version specified in `.python-version`, create a virtual environment however you desire and then install dependencies using this command:

```sh
$ pip install -r requirements-dev.lock
```

## Modifying/Adding code

Most of the SDK is generated code. Modifications to code will be persisted between generations, but may
result in merge conflicts between manual patches and changes from the generator. The generator will never
modify the contents of the `src/anthropic/lib/` and `examples/` directories.

## Adding and running examples

All files in the `examples/` directory are not modified by the generator and can be freely edited or added to.

```py
# add an example to examples/<your-example>.py

#!/usr/bin/env -S uv run python
…
```

```sh
$ chmod +x examples/<your-example>.py
# run the example against your api
$ ./examples/<your-example>.py
```

## Using the repository from source

If you’d like to use the repository from source, you can either install from git or link to a cloned repository:

To install via git:

```sh
$ pip install git+ssh://git@github.com/anthropics/anthropic-sdk-python.git
```

Alternatively, you can build from source and install the wheel file:

Building this package will create two files in the `dist/` directory, a `.tar.gz` containing the source files and a `.whl` that can be used to install the package efficiently.

To create a distributable version of the library, all you have to do is run this command:

```sh
$ uv build
# or
$ python -m build
```

Then to install:

```sh
$ pip install ./path-to-wheel-file.whl
```

## Running tests

Most tests require you to [set up a mock server](https://github.com/dgellow/steady) against the OpenAPI spec to run the tests.

```sh
$ ./scripts/mock
```

```sh
$ ./scripts/test
```

### Snapshots

Some tests use [inline-snapshot](https://15r10nk.github.io/inline-snapshot/latest/). To update them after making changes, rerun the tests with the `--inline-snapshot=fix` and `-n0` options:
```bash
./scripts/test --inline-snapshot=fix -n0
```

> [!NOTE]
> `inline-snapshot` is incompatible with [pytest-xdist](https://github.com/pytest-dev/pytest-xdist), so you need to disable parallel execution `(-n0)` when using the `--inline-snapshot` option.

In addition, some tests capture snapshots of the HTTP requests they make.
To refresh these snapshots, run the tests with the `--http-record` flag:
```bash
./scripts/test --inline-snapshot=fix --http-record -n0
```

> [!NOTE]
> Sometimes it makes sense to update only the inline snapshots `(--inline-snapshot=fix)` without refreshing the HTTP snapshots `(--http-record)`.
> This is useful when the endpoint hasn't changed, but your code handles the response differently and the assertions need updating.

## Linting and formatting

This repository uses [ruff](https://github.com/astral-sh/ruff) to lint and format the code in the repository.

To lint:

```sh
$ ./scripts/lint
```

To format and fix all ruff issues automatically:

```sh
$ ./scripts/format
```

## Publishing and releases

Changes made to this repository via the automated release PR pipeline should publish to PyPI automatically. If
the changes aren't made through the automated pipeline, you may want to make releases manually.

### Publish with a GitHub workflow

You can release to package managers by using [the `Publish PyPI` GitHub action](https://www.github.com/anthropics/anthropic-sdk-python/actions/workflows/publish-pypi.yml). This requires a setup organization or repository secret to be set up.

Don't publish from your own machine. `bin/publish-pypi` is only for that workflow, even with a `PYPI_TOKEN` set on
the environment.

## License

By contributing to this repository, you agree that your contributions are licensed under the Apache License, Version 2.0 (see [LICENSE](LICENSE)).
