# Migration guide

To upgrade to version 2 of the SDK, follow the [migration guide](https://platform.claude.com/docs/en/api/migration-2026-10-21#python) in the Claude API docs.

The rest of this file covers the earlier upgrade from `0.x` to v1.

# Migrating to v1

- [Upgrading](#upgrading)
- [Environment requirements](#environment-requirements)
- [The SDK is built on `httpx2`](#the-sdk-is-built-on-httpx2)
- [`.with_raw_response` returns the new response classes](#with_raw_response-returns-the-new-response-classes)
- [Removed: the legacy Text Completions API](#removed-the-legacy-text-completions-api)
- [Removed: deprecated request parameters](#removed-deprecated-request-parameters)
- [Removed: deprecated type aliases and exports](#removed-deprecated-type-aliases-and-exports)
- [Removed: deprecated helper arguments and behaviour](#removed-deprecated-helper-arguments-and-behaviour)
- [Header names are matched case-insensitively](#header-names-are-matched-case-insensitively)
- [bytes header values no longer work](#bytes-header-values-no-longer-work)
- [Bedrock: a region is now required](#bedrock-a-region-is-now-required)
- [Bedrock: unknown streaming events are skipped](#bedrock-unknown-streaming-events-are-skipped)
- [Quick reference](#quick-reference)

## Upgrading

```sh
pip install --upgrade "anthropic>=1,<2"
```

If you use Claude Code, the fastest route through the rest of this guide is to let it do the edits:
run `/claude-api upgrade python` in your project and review the diff.

A type checker (`pyright` / `mypy`) will flag almost everything below as an error after upgrading, which makes
it a good checklist even if you don't normally run one.

## Environment requirements

The minimum supported Python version has increased from 3.9 to 3.10.

Nothing else about your environment needs to change. In particular Pydantic v1 and v2 both remain supported.

## The SDK is built on `httpx2`

The SDK's HTTP layer moved from `httpx`, which is no longer actively maintained, to [`httpx2`](https://github.com/pydantic/httpx2) - an API-compatible fork maintained by the Pydantic team.

`httpx2` is a drop-in continuation of `httpx`, with the same classes, same behaviour, and security fixes included.
This only affects code that hands `httpx` objects **to** the SDK or inspects the ones it gets **back**.

If you only ever pass plain values (`timeout=30.0`, `max_retries=3`, …) there is _likely_ nothing for you to do.
The exception is tooling that hooks `httpx` itself rather than your code — tracing / APM instrumentation and HTTP
mocking libraries. Those keep working but silently stop seeing the SDK's requests until you point them at `httpx2`;
see [Tracing, instrumentation and mocking libraries](#tracing-instrumentation-and-mocking-libraries) below.

### Custom HTTP clients, transports, timeouts and limits

Anything you construct from `httpx` and pass to the client must now come from `httpx2`. The simplest edit is
to alias the import; the SDK's own re-exports (`anthropic.Timeout`, `anthropic.DefaultHttpxClient`,
`anthropic.DefaultAsyncHttpxClient`, `anthropic.DefaultAioHttpClient`) already point at `httpx2` and keep working
unchanged.

```python
# Before
import httpx
from anthropic import Anthropic, DefaultHttpxClient

client = Anthropic(
    timeout=httpx.Timeout(60.0, connect=5.0),
    http_client=DefaultHttpxClient(
        proxy="http://my.proxy.example",
        transport=httpx.HTTPTransport(local_address="0.0.0.0"),
    ),
)

# After
import httpx2 as httpx  # or `import httpx2` and rename the references
from anthropic import Anthropic, DefaultHttpxClient

client = Anthropic(
    timeout=httpx.Timeout(60.0, connect=5.0),
    http_client=DefaultHttpxClient(
        proxy="http://my.proxy.example",
        transport=httpx.HTTPTransport(local_address="0.0.0.0"),
    ),
)
```

Passing an `httpx.Client` / `httpx.AsyncClient` (from the old package) as `http_client=` raises a `TypeError`
at construction time, so this cannot fail silently.

If you would rather not edit imports — or other code in your application still imports `httpx` and has to
share clients, transports or exception types with the SDK — call `httpx2.alias_httpx()` once at start-up instead.
It makes `import httpx` (and `import httpcore`) resolve to `httpx2` (and `httpcore2`) for the whole process. It has
to run before anything imports `httpx` (it raises a `RuntimeError` otherwise), and it is meant for applications:
a library should never call it on behalf of its users.

```python
# the very first lines of your entry point
import httpx2

httpx2.alias_httpx()

import httpx  # this is now the httpx2 module

assert httpx.Client is httpx2.Client
```

### Response and error objects

The objects the SDK returns are now `httpx2` types: `APIStatusError.response`, `APIConnectionError.request`,
`response.http_response` / `.headers` / `.url` on raw responses, and the `response=` argument your custom
`http_client` event hooks receive. They have exactly the same attributes as before; only `isinstance` checks and
type annotations that name `httpx.Response` / `httpx.Request` / `httpx.Headers` need to switch to `httpx2`.

```python
# Before
def log_failure(err: anthropic.APIStatusError) -> None:
    response: httpx.Response = err.response
    print(response.status_code, response.headers.get("request-id"))


# After
def log_failure(err: anthropic.APIStatusError) -> None:
    response: httpx2.Response = err.response
    print(response.status_code, response.headers.get("request-id"))
```

### `aiohttp` support

`pip install anthropic[aiohttp]` and `http_client=DefaultAioHttpClient()` work as they did before.
However the `aiohttp` extra no longer installs the `httpx_aiohttp` package as it now ships inside the SDK.

### Tracing, instrumentation and mocking libraries

Libraries that observe or stub HTTP traffic by patching `httpx` — for example OpenTelemetry's
`HTTPXClientInstrumentor`, Sentry's `httpx` integration, [`respx`](https://lundberg.github.io/respx/),
`pytest-httpx` or `vcrpy` — patch the `httpx` package, which the SDK no longer uses. These libraries can silently
fail, making it difficult to identify failure points. You can holistically fix this by running `httpx2.alias_httpx()`
before anything else imports `httpx`.

In an application, call it at the top of your entry point as shown above. Under pytest, an early plugin is the
least intrusive way to run it before `respx` / `pytest-httpx` and your test modules are imported:

```python
# tests/_alias_httpx.py
import httpx2

httpx2.alias_httpx()  # makes `import httpx` / `import httpcore` resolve to httpx2 / httpcore2
```

```toml
# pyproject.toml
[tool.pytest.ini_options]
addopts = "-p tests._alias_httpx"
pythonpath = ["."]
```

### Removed old `httpx` re-exports

The top-level `anthropic.Transport` and `anthropic.ProxiesTypes` exports were unused aliases of `httpx` types and
are gone. Use `httpx2.BaseTransport`, `httpx2.AsyncBaseTransport` and `httpx2.Proxy` (or a proxy URL string) directly.

## `.with_raw_response` returns the new response classes

`.with_raw_response` used to return a `LegacyAPIResponse` class for both the sync and the async client. It now returns
the same `APIResponse` / `AsyncAPIResponse` classes that `.with_streaming_response` already used. Two things change:

**On the async client, reading the response is now async.** `parse()`, `read()`, `text()` and `json()` are
coroutines on `AsyncAPIResponse`.

```python
# Before
response = await client.messages.with_raw_response.create(...)
print(response.headers["request-id"])
message = response.parse()

# After
response = await client.messages.with_raw_response.create(...)
print(response.headers["request-id"])  # metadata is still plain attribute access
message = await response.parse()
```

**`.text` and `.content` became methods.** This applies to the sync client too. The new classes also expose
`json()` and the `iter_bytes()` / `iter_text()` / `iter_lines()` iterators directly, which previously meant
reaching for the underlying `response.http_response`.

| `LegacyAPIResponse` (before)                                                                      | `APIResponse` (sync, after)                                | `AsyncAPIResponse` (async, after)             |
| ------------------------------------------------------------------------------------------------- | ---------------------------------------------------------- | --------------------------------------------- |
| `response.parse()`                                                                                | `response.parse()`                                         | `await response.parse()`                      |
| `response.text`                                                                                   | `response.text()`                                          | `await response.text()`                       |
| `response.content`                                                                                | `response.read()`                                          | `await response.read()`                       |
| — (only `response.http_response.json()`)                                                          | `response.json()`                                          | `await response.json()`                       |
| — (only `response.http_response.iter_bytes()` …)                                                  | `response.iter_bytes()` / `.iter_text()` / `.iter_lines()` | `async for chunk in response.iter_bytes():` … |
| `.headers`, `.status_code`, `.url`, `.request_id`, `.retries_taken`, `.http_response`, `.elapsed` | unchanged                                                  | unchanged                                     |

## Removed: the legacy Text Completions API

`client.completions.create()` (the `/v1/complete` endpoint), its types (`Completion`,
`CompletionCreateParams`) and the `anthropic.HUMAN_PROMPT` / `anthropic.AI_PROMPT` prompt constants have been
removed. Every current model is served through the Messages API, which has been the recommended interface since
2023 — see [Using the Messages API](https://platform.claude.com/docs/en/build-with-claude/working-with-messages)
if you still have code calling the legacy endpoint.

## Removed: deprecated request parameters

These parameters were deprecated by the API and are no longer accepted by the generated methods (passing them is
a `TypeError`, and a type checker flags it). They are also gone from the per-request `params` of
`messages.batches.create()`, where a type checker flags the key but the SDK still forwards it at runtime:

| Method(s)                                                                                                                                                                                       | Removed parameter               | Use instead                                                                                                                                                                                                                                                                                                                                |
| ----------------------------------------------------------------------------------------------------------------------------------------------------------------------------------------------- | ------------------------------- | ------------------------------------------------------------------------------------------------------------------------------------------------------------------------------------------------------------------------------------------------------------------------------------------------------------------------------------------ |
| `messages.create()`, `messages.stream()`, `messages.parse()` and their `beta.messages` counterparts, `beta.messages.tool_runner()`, and the per-request `params` of `messages.batches.create()` | `temperature`, `top_p`, `top_k` | Remove them. Current models do not use these sampling parameters; for an older model that still does, pass them through `extra_body` (see below).                                                                                                                                                                                          |
| `beta.messages.create()`, `beta.messages.count_tokens()`, batch request params                                                                                                                  | `output_format`                 | `output_config={"format": {...}}` — see [structured outputs](https://platform.claude.com/docs/en/build-with-claude/structured-outputs). The `output_format=MyModel` argument of the `parse()` / `stream()` / `count_tokens()` / `tool_runner()` **helpers** still takes a type; those helpers no longer accept a schema dict there either. |

```python
# Before
client.beta.messages.create(
    ...,
    temperature=0.2,
    output_format={"type": "json_schema", "schema": Order.model_json_schema()},
)

# After
client.beta.messages.create(
    ...,
    output_config={"format": {"type": "json_schema", "schema": Order.model_json_schema()}},
)
# or let the helper build the schema and parse the result:
client.beta.messages.parse(..., output_format=Order)
```

The sampling parameters are only gone from the method signatures, not from the API: models that predate the
change still honour them. If you are pinned to such a model and really need a sampling setting, pass it through
`extra_body`, which is merged into the request JSON as-is (for `messages.batches.create()`, put the key straight into
the request's `params` dict):

```python
# Before
client.messages.create(..., model="claude-sonnet-4-6", temperature=0.2)

# After
client.messages.create(..., model="claude-sonnet-4-6", extra_body={"temperature": 0.2})
```

The `output_format=` argument of `messages.parse()` / `stream()` / `count_tokens()` and `beta.messages.parse()` /
`stream()` / `tool_runner()` now only accepts a **type**. `messages.stream()`,
`messages.count_tokens()` and `beta.messages.stream()` used to accept a raw schema dict there too and forward it as
`output_config.format`; that form raises a `TypeError` now. Pass schema dicts via `output_config` and keep
`output_format=` for classes — the `DeprecationWarning` that `beta.messages.parse()` / `stream()` / `tool_runner()` used to
emit for the class form is gone, since that is now the only form they take:

```python
# Before
client.messages.count_tokens(..., output_format={"type": "json_schema", "schema": {...}})
client.messages.count_tokens(..., output_format=Order)

# After
client.messages.count_tokens(..., output_config={"format": {"type": "json_schema", "schema": {...}}})
client.messages.count_tokens(..., output_format=Order)  # unchanged
```

## Removed: deprecated type aliases and exports

| Removed                                                                                                 | Replacement                                                                         |
| ------------------------------------------------------------------------------------------------------- | ----------------------------------------------------------------------------------- |
| `anthropic.types.beta.BetaBase64PDFBlockParam`                                                          | `anthropic.types.beta.BetaRequestDocumentBlockParam`                                |
| `anthropic.Transport`, `anthropic.ProxiesTypes` (and `anthropic._types.AsyncTransport` / `ProxiesDict`) | `httpx2.BaseTransport`, `httpx2.Proxy` (`httpx2.AsyncBaseTransport`)                |
| `anthropic.HUMAN_PROMPT`, `anthropic.AI_PROMPT`                                                         | none — see [the Text Completions section](#removed-the-legacy-text-completions-api) |
| `anthropic.lib.tools.agent_toolset.READ_MAX_BYTES`                                                      | `anthropic.lib.tools.agent_toolset.DEFAULT_MAX_FILE_BYTES`                          |

## Removed: deprecated helper arguments and behaviour

### `messages.parse(stream=True)`

`parse()` always performs a non-streaming request; the `stream` argument never worked and has been removed from
`messages.parse()` / `beta.messages.parse()`. Use the streaming helper, which supports the same structured
output types:

```python
# Before (which would crash)
client.messages.parse(..., output_format=Order, stream=True)

# After
with client.messages.stream(..., output_format=Order) as stream:
    for event in stream:
        ...
    order = stream.get_final_message().parsed_output
```

### `tool_runner(compaction_control=...)`

Client-side compaction in the tool runner (the `compaction_control=` argument and the `CompactionControl` dict)
has been removed in favour of server-side compaction, which summarises the conversation inside the API instead of
with an extra client round-trip:

```python
# Before
runner = client.beta.messages.tool_runner(
    ...,
    compaction_control={"enabled": True, "context_token_threshold": 100_000},
)

# After
runner = client.beta.messages.tool_runner(
    ...,
    betas=["compact-2026-01-12"],
    context_management={
        "edits": [
            {"type": "compact_20260112", "trigger": {"type": "input_tokens", "value": 100_000}}
        ]
    },
)
```

The trigger threshold must be at least 50,000 tokens. See [compaction](https://platform.claude.com/docs/en/build-with-claude/compaction)
for the other options (`pause_after_compaction`, custom `instructions`).

### Raw bytes as `body=` on `client.get/post/put/patch/delete`

The low-level request methods accepted `bytes` for `body=` with a deprecation warning. `body=` is now always
JSON-serialised and raw payloads go through `content=` (which also accepts iterators for streaming uploads):

```python
# Before
client.post("/v1/example", body=b"raw payload", cast_to=httpx.Response)

# After
client.post("/v1/example", content=b"raw payload", cast_to=httpx2.Response)
```

### `isinstance(stream, anthropic.Stream)` for message streams

`MessageStream` / `AsyncMessageStream` (what `client.messages.stream()` yields) stopped inheriting from
`Stream` / `AsyncStream` many releases ago; a compatibility shim kept `isinstance()` checks passing with a
`DeprecationWarning`. The shim is gone, so such checks now return `False`. Check for the concrete classes instead:

```python
# Before
from anthropic import Stream

if isinstance(obj, Stream):
    ...

# After
from anthropic.lib.streaming import MessageStream

if isinstance(obj, MessageStream):
    ...  # or `Stream` if you really mean a raw `create(stream=True)` stream
```

## Header names are matched case-insensitively

HTTP header names are case-insensitive, and the SDK now treats them that way everywhere it merges headers. An entry
in `default_headers`, `extra_headers`, `with_options(default_headers=...)` or the `ANTHROPIC_CUSTOM_HEADERS`
environment variable replaces a header of the same name whatever its casing — including the headers the SDK sets
itself — instead of being sent alongside it, and `omit` removes one the same way.

```python
from anthropic import Anthropic, omit

client = Anthropic(default_headers={"USER-AGENT": "my-app/1.0"})
client.messages.create(..., extra_headers={"X-Stainless-Timeout": omit})

# Before: sent `User-Agent: Anthropic/Python ...` and `USER-AGENT: my-app/1.0`, and still sent `x-stainless-timeout`
# After:  sends `USER-AGENT: my-app/1.0` and no `x-stainless-timeout` header
```

If you relied on two casings of a name producing two header lines, send one comma-joined value instead.

## `bytes` header values no longer work

Previously even though the type annotations did not allow it, you could pass `bytes` as header values, this now raises an error:

```python
# Before (worked despite the type error)
client.messages.create(..., extra_headers={"X-Signature": signature_bytes})

# After
client.messages.create(..., extra_headers={"X-Signature": signature_bytes.decode()})
```

## Bedrock: a region is now required

`AnthropicBedrock` / `AsyncAnthropicBedrock` used to log a warning and silently fall back to `us-east-1` when no
AWS region could be found. They now raise a `ValueError` at construction time instead.

The region is resolved from, in order:

- the `aws_region=` argument
- the `AWS_REGION` / `AWS_DEFAULT_REGION` environment variables
- the configuration of the boto3 session for the given `aws_profile` (previously the profile argument was ignored for region lookup).

```python
# Before — implicitly us-east-1 if nothing was configured
client = AnthropicBedrock()

# After
client = AnthropicBedrock(aws_region="us-east-1")  # or export AWS_REGION / configure your profile
```

## Bedrock: unknown streaming events are skipped

Previously all streaming events that the Bedrock API returned would be yielded by the SDK, now they are skipped.

The only known case this affects is an `amazon-bedrock-invocationMetrics` event.

If you made use of this event please open an issue to let us know.

## Quick reference

| You have…                                                                             | Do this                                                                           |
| ------------------------------------------------------------------------------------- | --------------------------------------------------------------------------------- |
| Python 3.9                                                                            | upgrade to Python ≥ 3.10                                                          |
| `import httpx` objects passed to / received from the SDK                              | `import httpx2 as httpx` (or rename); annotations `httpx.X` → `httpx2.X`          |
| `respx` / `pytest-httpx` / `vcrpy`, or OpenTelemetry / Sentry `httpx` instrumentation | run `httpx2.alias_httpx()` before anything imports `httpx`                        |
| `httpx_aiohttp` in your requirements                                                  | drop it; `anthropic[aiohttp]` is enough                                           |
| `await client.….with_raw_response.…()` then `.parse()` / `.text` / `.content`         | `await response.parse()` / `await response.text()` / `await response.read()`      |
| sync `.with_raw_response` then `.text` / `.content`                                   | `response.text()` / `response.read()`                                             |
| `client.completions.create()`, `HUMAN_PROMPT`, `AI_PROMPT`                            | move to `client.messages.create()`                                                |
| `temperature=` / `top_p=` / `top_k=` on message methods                               | remove; use `extra_body={"temperature": ...}` if an older model still needs it    |
| `output_format={...}` (a schema dict) on any message method or helper                 | `output_config={"format": {...}}`; helpers keep `output_format=Model` for a class |
| `BetaBase64PDFBlockParam`                                                             | `BetaRequestDocumentBlockParam`                                                   |
| `anthropic.Transport` / `ProxiesTypes` (or `anthropic._types.AsyncTransport`)         | `httpx2.BaseTransport` / `Proxy` / `AsyncBaseTransport`                           |
| `messages.parse(stream=True)`                                                         | `messages.stream(...)`                                                            |
| `tool_runner(compaction_control=...)`                                                 | server-side `context_management` compaction                                       |
| `client.post(..., body=b"...")`                                                       | `content=b"..."`                                                                  |
| `isinstance(x, Stream)` meant for message streams                                     | `isinstance(x, MessageStream)`                                                    |
| two casings of one header name across `default_headers` / `extra_headers`             | the later one now replaces the earlier; join the values yourself if you need both |
| `bytes` header values                                                                 | `.decode()` them — header values must be `str`                                    |
| `AnthropicBedrock()` with no region configured                                        | pass `aws_region=` or set `AWS_REGION`                                            |
| `agent_toolset.READ_MAX_BYTES`                                                        | `DEFAULT_MAX_FILE_BYTES`                                                          |
