# Anthropic SDK for Python

[![PyPI version](https://img.shields.io/pypi/v/anthropic.svg)](https://pypi.org/project/anthropic/)

The Anthropic SDK for Python provides access to the [Claude API](https://docs.anthropic.com/en/api/) from Python applications.

## Documentation

Full documentation is available at **[platform.claude.com/docs/en/api/sdks/python](https://platform.claude.com/docs/en/api/sdks/python)**.

## Installation

```sh
pip install anthropic
```

Upgrading from a `0.x` release? See the [v1 migration guide](MIGRATION.md).

## Getting started

```python
import os
from anthropic import Anthropic

client = Anthropic(
    api_key=os.environ.get("ANTHROPIC_API_KEY"),  # This is the default and can be omitted
)

message = client.messages.create(
    max_tokens=1024,
    messages=[
        {
            "role": "user",
            "content": "Hello, Claude",
        }
    ],
    model="claude-opus-5-6",
)
print(message.content)
```

## Requirements

Python 3.10+

## Contributing

See [CONTRIBUTING.md](./CONTRIBUTING.md).

## License

This project is licensed under the Apache License, Version 2.0. See the [LICENSE](LICENSE) file for details. Versions released before the change from the MIT License, and third-party contributions merged before it, remain under the MIT License. See [LICENSE-MIT](LICENSE-MIT).
