# Review instructions

## Report these as Important, as well as functional bugs

- A violation of this repository's `CLAUDE.md`. Quote the rule
- A new public name, parameter or option that the PR description does not list
- A new hand-written public name, parameter or option with a word in the wrong
  case, unless it overrides or implements an existing one, or is the same option
  on another client. In PascalCase and camelCase:
  - An initialism must be in capitals (`APIKey`, `UserID`), unless it starts a camelCase name
  - A product name that isn't an initialism must keep its capitals (`GitLab`)
- A behavior change that still applies with the PR's feature switched off
- A client-side copy of validation that the API does
- A new runtime check of an API response, including a model's tool input, or a
  new runtime type check of input the caller's types cover, even in a language
  that doesn't enforce them, where the code could go on without it. A clearer
  error for a value that would fail anyway isn't a reason, and neither is being
  more idiomatic or more robust. This rule doesn't cover a null check on an
  optional value, a value that decides a security or permission question, a tool
  runner parsing a model's tool input into the tool's declared type, or reading
  into an error body that may not be an object, where that read would otherwise
  throw, though the fields it reads still pass through as-is
- Code that validates, reorders, defaults or drops part of a request the caller
  built
- Code that fails on an enum member, union variant or field this version does
  not know
- A fix made to one copy of logic that exists more than once
- A behavior change with no test that fails before it and passes after
- A hand-written list of fields, variants or names that generated code also
  carries, where a missed member would cause a bug, with no tripwire test
- A comment that restates the code, or that runs past three lines on a symbol
  that is not public

## Don't report these

- A missing runtime check of an API response, a missing runtime type check of
  input the caller's types cover, or missing client-side validation. Don't
  suggest one as an idiom or for robustness. The exceptions are a value that
  decides a security or permission question, and reading into an error body that
  may not be an object, where that read would otherwise throw, though the fields
  it reads still pass through as-is
- What an application can do to its own process, credentials or telemetry

## This repository's own rules

The generator writes the rest of this file. Rules for reviewing this
repository's hand-written code go in this section, and a change anywhere else in
the file belongs in the generator.

### Report these as Important, as well as functional bugs

- A new public method on `Messages` or `AsyncMessages` in
  `src/anthropic/resources/beta/messages/messages.py` that
  `src/anthropic/_cloud_clients/bedrock/_beta_messages.py` or
  `src/anthropic/_cloud_clients/vertex/_beta_messages.py` does not assign. An endpoint the
  platform does not serve may be left off
- A hand-written method that repeats a generated method's parameters, as
  `stream` and `parse` repeat `create`, with no `assert_signatures_in_sync` or
  `assert_overloads_in_sync` test
- Code that drops keys a model does not declare from tool input Claude wrote
- An `isinstance`, `None` or `callable` check for a case the value's type
  already rules out, where the diff widens the annotation or adds a
  `reportUnnecessaryIsInstance` or `reportUnnecessaryComparison` suppression to
  keep it, unless a wrong value would be a security problem
- A blocking subprocess, request-signing or credential-refresh call in an
  `async def`, outside `asyncify` (from `_utils`) or `anyio.to_thread.run_sync`
- A `TypeAlias`, plain assignment or empty `BaseModel` subclass that only
  renames an existing type, unless it keeps an old public name importable
- An error exported from `src/anthropic/tools/browser.py` or
  `src/anthropic/tools/computer.py` that is not specific to that toolset.
  `src/anthropic/tools/__init__.py` exports shared errors
- A `*Param(...)` constructor in a Markdown doc or `examples/`, where request
  params are dict literals
- Code that `./scripts/format` would change, such as missing blank lines between
  tests. CI does not check formatting

### Don't report these

- A platform client constructor argument left out of `copy()` when `__init__`
  only uses it to derive another argument, such as `base_url`
- `Args:` in an `__init__` docstring that repeats the async twin's `__init__`
- Keys a parsed model does not declare, which stay on the parsed object
- `from anthropic` in a docstring's example code
