# Browser toolset

`browser_toolset_20260801` is a *toolset*: one `tools[]` entry that declares a family of member tools (`navigate`, `screenshot`, `left_click`, …). Each call arrives as a `tool_use` block whose `name` is the member and whose `toolset_name` is `"browser"`.

The SDK ships no browser driver and no URL policy. It ships the abstract class a driver subclasses. Before a call reaches the driver, the SDK runs your `url_policy` (on `navigate`), your `file_policy` (on `file_upload`) and then your `confirm` (on every call). An example driver for the Chrome DevTools Protocol is in [claude-quickstarts](https://github.com/anthropics/claude-quickstarts).

## Quick start

```py
from anthropic import Anthropic
from my_browser import MyBrowser, example_policy  # your driver and your URL policy, both shown below

with MyBrowser(backend, url_policy=example_policy(["example.com", "iana.org"])) as browser:
    runner = Anthropic().beta.messages.tool_runner(
        model="claude-sonnet-5-6",
        max_tokens=1024,
        tools=[browser],
        messages=[{"role": "user", "content": "Open example.com and tell me the page heading."}],
    )
    for message in runner:
        print(message)
```

- You close the browser. The runner ([tools.md](tools.md#tool-runner)) never does, so one instance can serve several runs.
- The runner runs a turn's browser actions in order and stops at the first one that fails or is refused. Other tools in the turn still run.
- Before you deploy a driver, read [Running a browser toolset safely](#running-a-browser-toolset-safely).

Without the runner, pass `browser` in the `tools` of `client.beta.messages.create()` and answer each browser `tool_use` in the reply (`message` below) with `browser.tool_result(tool_use)`. A refusal or failure comes back as an `is_error` result, and your loop must not run the turn's later browser actions:

```py
from anthropic.types.beta import BetaToolResultBlockParam

uses = [b for b in message.content if b.type == "tool_use" and b.toolset_name == browser.toolset_name]
results: list[BetaToolResultBlockParam] = []
for use in uses:
    if results and results[-1].get("is_error"):  # a skipped tool_use still needs a result
        results.append({
            "type": "tool_result", "tool_use_id": use.id, "toolset_name": use.toolset_name, "is_error": True,
            "content": "Not executed: an earlier action in this turn failed.",
        })
    else:
        results.append(browser.tool_result(use))
```

## Implement a driver

```py
from anthropic.tools.browser import (
    BetaAbstractBrowserToolset20260801, BetaBrowserNavigateResult, BetaBrowserState,
    BetaScreenshotResult, BetaToolsetCallContext,
)
from anthropic.types.beta import BetaBrowserLeftClickInput, BetaBrowserNavigateInput, BetaBrowserScreenshotInput

class MyBrowser(BetaAbstractBrowserToolset20260801):
    def __init__(self, backend, **options):
        super().__init__(**options)
        self.backend = backend  # whatever reaches your browser: a DevTools client, a hosted browser's API

    def _browser_state(self, context: BetaToolsetCallContext) -> BetaBrowserState:
        return BetaBrowserState(
            tabs=[{"tab_id": t.id, "title": t.title, "url": t.url, "active": t.active} for t in self.backend.tabs()],
            state_changes=self.backend.drain_changes(),
        )

    def navigate(self, context: BetaToolsetCallContext, input: BetaBrowserNavigateInput) -> BetaBrowserNavigateResult:
        page = self.backend.goto(input.url, input.tab_id)  # as the model wrote it: see Addresses
        return BetaBrowserNavigateResult(url=page.url, status=page.status, title=page.title)

    def screenshot(self, context: BetaToolsetCallContext, input: BetaBrowserScreenshotInput) -> BetaScreenshotResult:
        return BetaScreenshotResult(data=self.backend.png_base64(input.tab_id))

    def left_click(self, context: BetaToolsetCallContext, input: BetaBrowserLeftClickInput) -> None:
        self.backend.click(input.target, input.tab_id)

    def close(self) -> None:
        super().close()  # first: it waits for calls in flight
        self.backend.close()
```

Override the members your backend supports. A member you don't override is sent to the API as `enabled: false`. `input` is the parsed `BetaBrowser<Member>Input`, and its docstring is the member's contract. For `AsyncAnthropic`, subclass `BetaAsyncAbstractBrowserToolset20260801`, whose members, `_browser_state` and `close` are `async def`. Import the names in this guide from `anthropic.tools.browser`, the errors from `anthropic.tools`, and the generated inputs, blocks and `*Param` types from `anthropic.types.beta`.

Members: `navigate`, `list_tabs`, `new_tab`, `switch_tab`, `close_tab`, `read_page`, `get_page_text`, `read_console`, `read_network`, `find`, `form_input`, `file_upload`, `scroll_to`, `screenshot`, `zoom`, `left_click`, `right_click`, `middle_click`, `double_click`, `triple_click`, `hover`, `left_click_drag`, `left_mouse_down`, `left_mouse_up`, `mouse_move`, `scroll`, `type`, `key`, `hold_key`, `wait`, `javascript_exec`.

- **State.** Every driver implements `_browser_state(context)`, its report of the browser. The SDK calls it after every call, failed and refused ones included. Return every open tab and drain your state changes: tabs opened and downloads (the generated `BetaBrowserStateChange*Param` types), and a `BetaDialogDismissed(kind=..., message=...)` for every native dialog you dismiss, since no member answers a dialog. Catch failures inside it: an exception from it stops the run.
- **Tabs.** Mark exactly one tab `active`, truthfully, and honor `tab_id` in every member that takes one: `confirm` is shown the tab URL from your last report, not from the browser. After `new_tab`, the new tab must be the only active one, or the call fails.
- **Results.** Each member's signature in the base class gives its return type. A string is text for the model: at most one line from an action such as a click. The SDK sends the text of a reading member such as `get_page_text` uncut, so bound its length. The model does not see what `new_tab`, `switch_tab` and `list_tabs` return: it reads the `browser_state` block.
- **Addresses.** `navigate` receives `input.url` as the model wrote it, or the word `back`, `forward` or `reload`. Read the address the way your `url_policy` does: add `https://` when it has no scheme, and refuse every other scheme you don't mean to open, such as `javascript:`, `view-source:`, `data:` and `file:`.
- **Coordinates.** Coordinates are viewport pixels, in the frame of a full-viewport screenshot. Capture the viewport, not the full page, at device scale factor 1, or scale the coordinates yourself. The SDK never resizes an image, and the API rejects one over [the model's image limits](https://platform.claude.com/docs/en/agents-and-tools/tool-use/computer-use-tool#handle-coordinate-scaling-for-higher-resolutions).
- **Input values.** The SDK checks the types in `input`, not the values. Raise `ToolError` for a `wait` or `hold_key` `duration` longer than you support.
- **Errors.** When a member raises `ToolError` or any other exception, the model reads its text, unredacted, and the run continues. Keep paths and URLs out of it and use fixed phrases, in `download_failed.error` too: never `str(exc)`. A `ToolsetUsageError`, a mistake in your code or options, propagates and stops the run.
- **Try it without the API.** Pass a hand-built `BetaToolUseBlock` to `tool_result()`, which runs the policies and `confirm` too: `browser.tool_result(BetaToolUseBlock(type="tool_use", id="toolu_1", toolset_name="browser", name="navigate", input={"url": "example.com"}))`.

## Options

To change an option, build a new toolset and a new runner. An exception from `url_policy`, `file_policy` or `confirm` refuses the call.

| option | what it is | left unset |
|---|---|---|
| `configs` | `{"<member>": {"enabled": bool}}`, which turns a member on or off | `file_upload`, `read_console`, `read_network` and `javascript_exec` stay off |
| `url_policy` | `(context, url) -> None`, your check on the address of each `navigate` | `navigate` is not checked |
| `file_policy` | a `BetaFilePolicy`, such as `BetaLocalFilePolicy` | uploads are refused, and download paths stay hidden |
| `confirm` | `(context) -> bool`, asked before every call | nothing is asked |
| `tool_configs` | other fields of the `tools[]` entry, such as `{"cache_control": {"type": "ephemeral"}}` | none are sent |

**Approval.** Only `True` from `confirm(context)` approves: any other answer refuses the call (raise `ToolError` to word the refusal). Return `True` for the members you don't gate. `javascript_exec` and `file_upload` cannot be enabled without a `confirm`.

`context.tab_url` is the target tab's URL in the driver's last report. The page may have moved since, and the approved call runs wherever the tab is by then. `None` (the first call, a tab the report does not list) means the page is unknown, not that the tab is empty. If you remember approvals per site, ask again whenever the URL is missing or has no host (`about:blank`, a browser error page).

Show the approver the member, the page and the input, with every invisible character escaped (in `tab_url` too): the model may be relaying page content, and what the approver reads must be what runs.

```py
import json
from anthropic.tools.browser import BetaConfirmContext

def confirm(context: BetaConfirmContext) -> bool:
    if context.member not in {"javascript_exec", "file_upload"}:
        return True
    # json.dumps escapes every non-ASCII and control character; ask_user is how you ask a person
    page = json.dumps(context.tab_url) if context.tab_url else "an unknown page"
    return ask_user(f"Allow {context.member} on {page}?\n{json.dumps(context.input.to_dict(), indent=2)}")
```

**Hooks.** Override `execute(context, name, input)` and call `super().execute(...)` to run code around every call, or skip `super()` to forward every call to a remote browser. It runs after the policies and `confirm`, so nothing checks an input you change there. Overriding `execute` marks every member as served, so the model is offered every member that is on by default: turn off the ones you don't serve in `configs`.

## Running a browser toolset safely

The pages the model visits steer its actions: a page can try to point the browser at internal services, pull files off the host or trigger consequential actions. Do all of this before you run a driver against anything but a throwaway profile.

1. **Pass a `url_policy`.** Left unset, `navigate` is not checked. See [URL policy](#url-policy).
2. **Intercept requests in the driver.** The policy sees only the address the model asks for: not a redirect, a subresource or a navigation a page starts. The toolset does not expose the policy, so keep it (`self._policy = options.get("url_policy")`) and call it from your request handler as `self._policy(BetaURLContext(), url)`. An async policy refuses nothing unless you await it. Abort the request on any exception, and report a page-started navigation you refuse as a `BetaNavigationRefused()` state change.
3. **Put egress rules on the browser's container.** Allow only the hosts the task needs. This is the backstop: interception does not see every request. An open DevTools port is unauthenticated full control of the browser and bypasses the policies and `confirm`, so let only the model loop's host reach it.
4. **Pass a `file_policy`, or leave `file_upload` off.** `file_upload` lets the page the model is browsing read files from the browser host. See [File policy](#file-policy).
5. **Gate consequential members with `confirm`.** It sees the member, its input and the tab's URL, not what a click does. Ask a person for `javascript_exec` and `file_upload` everywhere, and for clicks, `type`, `key` and `form_input` on sites where purchases, messages or accepting terms can happen.
6. **Isolate the browser.** Run it in one container or VM per session, with a fresh profile, no credentials, no mounts beyond the upload roots and the download directory, and no filesystem shared with other tools the model can call. Keep the model loop, the toolset and the API key outside it.
7. **Treat everything a page returns as untrusted.** That includes titles, URLs, file names and downloaded files: never execute, store as trusted or forward them unchecked. URLs reach the model and `confirm` unredacted, with any credentials and `data:` bodies.

**Hosted browsers.** Egress rules and isolation (3, 6) are the provider's, so a request your interception misses can reach whatever the provider's network can. A hosted browser cannot mount your upload roots: refuse path uploads and use `document_ids`, or check paths where the browser runs.

### URL policy

`url_policy(context, url)` returns `None` to allow and raises `ToolError` to refuse. `url` is the string exactly as the model wrote it: not trimmed, not normalized, no scheme added. `back`, `forward` and `reload` are not put to the policy.

```py
import re
from urllib.parse import urlsplit
from anthropic.tools import ToolError
from anthropic.tools.browser import BetaURLContext, BetaURLPolicy

def example_policy(allowed_hosts: list[str]) -> BetaURLPolicy:
    """An example, not a production policy: http(s) pages on the allowed hosts or their subdomains."""
    hosts = [host for host in (entry.strip().lower().rstrip(".") for entry in allowed_hosts) if host]

    def policy(_context: BetaURLContext, url: str) -> None:
        # A browser, or a strip() in your driver, drops these before the scheme is read: " file:" would pass below.
        if re.search(r"[\s\x00-\x1f\x7f]", url):
            raise ToolError("blocked: the address contains whitespace or a control character")
        # Judge what the browser will open: no scheme means https://, and a backslash reads as a slash.
        with_scheme = url if re.match(r"[a-z][a-z0-9+.-]*:", url, re.I) else f"https://{url}"
        parts = urlsplit(with_scheme.replace("\\", "/"))  # a parse error raises, which also refuses
        host = (parts.hostname or "").lower()
        if parts.scheme not in ("http", "https") or not any(host == h or host.endswith("." + h) for h in hosts):
            raise ToolError(f"blocked: {url} is not on an allowed host")

    return policy
```

A production policy needs more: parse the address the way a browser reads it, and account for the many spellings one host or IP address has. This one reads a bare `localhost:3000` as a scheme and refuses it.

### File policy

`BetaLocalFilePolicy` is the `file_policy` the SDK ships. It judges paths on the machine that runs the SDK, so mount the upload roots at the same path in the browser's container. To write your own, implement `BetaFilePolicy` and build on `beta_check_upload_path(path, roots)`.

```py
from anthropic.tools.browser import BetaLocalFilePolicy

browser = MyBrowser(
    backend,
    configs={"file_upload": {"enabled": True}},  # MyBrowser must also implement file_upload
    confirm=confirm,
    file_policy=BetaLocalFilePolicy(
        upload_roots=["/task/uploads"],
        upload_document_ids=["file_011CNha8iCJcU1wXNR6q4V8w"],  # Files API documents the model may attach
        download_dir="/task/downloads",
    ),
)
```

- Create the upload roots first: a missing root grants nothing. A file must exist to be uploaded, and a symlink below a root must be relative and stay in that root. Let nothing the model can reach write to them, because the check runs once, before the driver opens the file.
- Point the driver at one dedicated download directory, outside every upload root and out of reach of the model's other tools. `download_dir` does not move downloads: it bounds the paths the model may see, and only with `expose_download_paths=True`.
