# Computer toolset

`computer_toolset_20260801` is one `tools[]` entry that gives the model a family of desktop tools (`screenshot`, `left_click`, `type`, …), which the SDK's identifiers call *members*. The SDK ships no desktop driver: you subclass `BetaAbstractComputerToolset20260801` and implement the tools your backend supports.

## Quick start

```py
from anthropic import Anthropic
from my_desktop import MyDesktop, confirm  # both shown below

with MyDesktop(backend, confirm=confirm) as desktop:
    runner = Anthropic().beta.messages.tool_runner(
        model="claude-sonnet-5-6",
        max_tokens=1024,
        tools=[desktop],
        messages=[{"role": "user", "content": "Open the calculator and compute 17 * 23."}],
    )
    for message in runner:
        print(message)
```

- You close the desktop. The runner ([tools.md](tools.md#tool-runner)) never does.
- The runner runs a turn's computer actions in order and stops at the first one that fails or is refused. Other tools in the turn still run.

Without the runner, pass `desktop` in the `tools` of `client.beta.messages.create()` and answer each computer `tool_use` in the reply (`message` below) with `desktop.tool_result(tool_use)`. A refusal or failure comes back as an `is_error` result, and your loop must not run the turn's later computer actions:

```py
from anthropic.types.beta import BetaToolResultBlockParam

uses = [b for b in message.content if b.type == "tool_use" and b.toolset_name == desktop.toolset_name]
results: list[BetaToolResultBlockParam] = []
for use in uses:
    if results and results[-1].get("is_error"):  # a skipped tool_use still needs a result
        results.append({
            "type": "tool_result", "tool_use_id": use.id, "toolset_name": use.toolset_name, "is_error": True,
            "content": "Not executed: an earlier computer action in this turn failed.",
        })
    else:
        results.append(desktop.tool_result(use))
```

## Implement a driver

```py
from anthropic.tools.computer import BetaAbstractComputerToolset20260801, BetaScreenshotResult, BetaToolsetCallContext
from anthropic.types.beta import BetaComputerLeftClickInput, BetaComputerScreenshotInput, BetaComputerTypeInput

class MyDesktop(BetaAbstractComputerToolset20260801):
    def __init__(self, backend, **options):
        super().__init__(**options)
        self.backend = backend  # whatever reaches your desktop: a VNC client, a remote-desktop API, xdotool

    def screenshot(self, context: BetaToolsetCallContext, input: BetaComputerScreenshotInput) -> BetaScreenshotResult:
        return BetaScreenshotResult(data=self.backend.png_base64())

    def left_click(self, context: BetaToolsetCallContext, input: BetaComputerLeftClickInput) -> None:
        self.backend.click(input.coordinate, input.text)  # see Coordinates

    def type(self, context: BetaToolsetCallContext, input: BetaComputerTypeInput) -> None:
        self.backend.type(input.text)

    def close(self) -> None:
        super().close()  # first: it waits for calls in flight
        self.backend.close()
```

Override the tools your backend supports: `key`, `hold_key`, `type`, `cursor_position`, `mouse_move`, `left_mouse_down`, `left_mouse_up`, `left_click`, `left_click_drag`, `right_click`, `middle_click`, `double_click`, `triple_click`, `scroll`, `wait`, `screenshot`, `zoom`. `input` is the parsed `BetaComputer<Tool>Input` from `anthropic.types.beta`, and its docstring is the tool's contract. A tool you don't override is sent to the API as `enabled: false`. For `AsyncAnthropic`, subclass `BetaAsyncAbstractComputerToolset20260801`, whose tools and `close` are `async def`.

- **Results.** `screenshot` and `zoom` return a `BetaScreenshotResult`, and `cursor_position` a `BetaComputerCursorPositionResult`. Every other tool returns nothing, or one line of text for the model. The SDK never resizes an image, and the API rejects one over [the model's image limits](https://platform.claude.com/docs/en/agents-and-tools/tool-use/computer-use-tool#handle-coordinate-scaling-for-higher-resolutions). Capture a `zoom` region at display resolution, not from the scaled screenshot.
- **Coordinates.** Every coordinate the model sends is in pixels of the full screenshot, not of the display or a `zoom` image. Your driver scales them to display pixels, reports `cursor_position` back in screenshot pixels (rounded to `int`), and keeps the capture size fixed for the session.
- **Input values.** The SDK checks the types in `input`, not the values. Raise `ToolError` for a coordinate outside the display (don't clamp it) and for a `duration`, `repeat` or `scroll_amount` your backend should not honor.
- **Errors.** When a tool raises `ToolError` (from `anthropic.tools`) or any other exception, the model reads its text, unredacted, and the run continues. Keep error text to fixed phrases: an exception's message can carry screen content, a host name or a session token. A `ToolsetUsageError`, a mistake in your code or options, propagates and stops the run.
- **Try it without the API.** Pass a hand-built `BetaToolUseBlock` (from `anthropic.types.beta`) to `tool_result()`: `desktop.tool_result(BetaToolUseBlock(type="tool_use", id="toolu_1", toolset_name="computer", name="left_click", input={"coordinate": [640, 360]}))`.

## Options

- `configs={"zoom": {"enabled": False}}` turns a tool off.
- `tool_configs={"cache_control": {"type": "ephemeral"}}` sets `cache_control` on the `tools[]` entry.
- `confirm=confirm` is asked before each call runs, and only `True` approves: any other answer refuses the call, and so does an exception (raise `ToolError` to word the refusal). Without one, nothing is asked, clicks included. The constructor requires one while `type`, `key` or `hold_key` is enabled. Turning them off doesn't stop key presses, because the `text` of a click, scroll or drag still reaches your driver. Show the approver the tool and its input, with every invisible character escaped: the model may be relaying screen content, and what the approver reads must be what runs.

```py
import json
from anthropic.tools.computer import BetaComputerConfirmContext

def confirm(context: BetaComputerConfirmContext) -> bool:
    # the `text` of a click, scroll or drag can press any key
    if context.member not in {"type", "key", "hold_key"} and not getattr(context.input, "text", None):
        return True
    # json.dumps escapes every non-ASCII and control character
    return ask_user(f"Allow {context.member}?\n{json.dumps(context.input.to_dict(), indent=2)}")
```

**Hooks.** Override `execute(context, name, input)` and call `super().execute(...)` to run code around every call, or skip `super()` to forward every call to a remote desktop. It runs after `confirm`, so nothing checks an input you change there. Overriding `execute` marks every tool as served, so the model is offered all of them: turn off the ones you don't serve in `configs`.

## Running a computer toolset safely

What is on the screen steers the model: a page, a document or a message can try to make it type into the wrong window or trigger consequential actions. Before you run a driver against anything but a throwaway machine:

1. **Isolate the desktop.** Run it in one container or VM per session, with no credentials or host mounts and egress only to the hosts the task needs. Keep the model loop, the toolset and the API key outside it.
2. **Gate consequential actions with `confirm`.** It sees the tool and its input, not what a click does on the screen. If the desktop has applications that can send, pay or delete, have a person approve clicks too. With a terminal, a run dialog or a launcher focused, whatever is typed runs as a command. The `text` of a click, scroll or drag can press any key, so ask about those calls too.
3. **Treat the screen as untrusted.** Never execute, store as trusted or forward screen contents, window titles or clipboard text unchecked.
