# Message Helpers

## Streaming Responses

```python
async with client.messages.stream(
    max_tokens=1024,
    messages=[
        {
            "role": "user",
            "content": "Say hello there!",
        }
    ],
    model="claude-sonnet-5-6",
) as stream:
    async for text in stream.text_stream:
        print(text, end="", flush=True)
    print()
```

`client.messages.stream()` returns a `MessageStreamManager`, which is a context manager that yields a `MessageStream` which is iterable, emits events and accumulates messages.

Alternatively, you can use `client.messages.create(..., stream=True)` which returns an
iterable of the events in the stream and uses less memory (most notably, it does not accumulate a final message
object for you).

The stream will be cancelled when the context manager exits but you can also close it prematurely by calling `stream.close()`.

See an example of streaming helpers in action in [`examples/messages_stream.py`](examples/messages_stream.py).

> [!NOTE]
> The synchronous client has the same interface just without `async/await`.

### Lenses

#### `.text_stream`

Provides an iterator over just the text deltas in the stream:

```py
async for text in stream.text_stream:
    print(text, end="", flush=True)
print()
```

### Events

The events listed here are just the event types that the SDK extends, for a full list of the events returned by the API, see [these docs](https://docs.anthropic.com/en/api/messages-streaming#event-types).

```py
from anthropic import AsyncAnthropic

client = AsyncAnthropic()

async with client.messages.stream(
    max_tokens=1024,
    messages=[
        {
            "role": "user",
            "content": "Say hello there!",
        }
    ],
    model="claude-sonnet-5-6",
) as stream:
    async for event in stream:
        if event.type == "text":
            print(event.text, end="", flush=True)
        elif event.type == 'content_block_stop':
            print('\n\ncontent block finished accumulating:', event.content_block)

    print()

# you can still get the accumulated final message outside of
# the context manager, as long as the entire stream was consumed
# inside of the context manager
accumulated = await stream.get_final_message()
print("accumulated message: ", accumulated.to_json())
```

#### `text`

This event is yielded whenever a text `content_block_delta` event is returned by the API & includes the delta and the accumulated snapshot, e.g.

```py
if event.type == "text":
    event.text  # " there"
    event.snapshot  # "Hello, there"
```

#### `input_json`

This event is yielded whenever a JSON `content_block_delta` event is returned by the API & includes the delta and the accumulated snapshot, e.g.

```py
if event.type == "input_json":
    event.partial_json  # ' there"'
    event.snapshot  # '{"message": "Hello, there"'
```

#### `message_stop`

The event is fired when a full Message object has been accumulated.

```py
if event.type == "message_stop":
    event.message  # Message
```

#### `content_block_stop`

The event is fired when a full ContentBlock object has been accumulated.

```py
if event.type == "content_block_stop":
    event.content_block  # ContentBlock
```

With `resumption` enabled and the `resumption-2026-10-08` beta, a response can stop in the middle of a block. In `client.beta.messages.stream()`:

- `event.incomplete` is `True` for the block that was cut off, and `event.content_block` is an `incomplete_*` block, such as `incomplete_tool_use`. The message has it in `incomplete_content`, not `content`.
- When you resume the turn, the response repeats the output of that block. Events for the repeated output have `replayed` set to `True`, and `.text_stream` skips them.

### Methods

#### `await .close()`

Aborts the request.

#### `await .until_done()`

Blocks until the stream has been read to completion.

#### `await .get_final_message()`

Blocks until the stream has been read to completion and returns the accumulated `Message` object.

#### `await .get_final_text()`

> [!NOTE]
> Currently the API will only ever return 1 content block

Blocks until the stream has been read to completion and returns all `text` content blocks concatenated together.

## Message Threads

A message thread (beta) keeps the conversation on the server, so each request sends only the new messages instead of the whole history. `client.beta.messages.thread(...)` takes what `create()` takes and sends nothing until the first turn.

```py
thread = client.beta.messages.thread(
    model="claude-sonnet-5-6",
    max_tokens=1024,
    system="You are a support agent for Acme.",
)

first = thread.send({"role": "user", "content": "My order #4821 hasn't arrived."})
second = thread.send({"role": "user", "content": "It's been two weeks."})
```

`thread.tool_runner()` runs the [tool loop](tools.md#tool-runner) over this thread.

With `resumption` enabled and the `resumption-2026-10-08` beta, a reply can stop before it is complete. To resume it, call `send()` with no messages. If `thread.tool_runner()` stopped there, call it again instead. A runner from `client.beta.messages.tool_runner()` doesn't expose its thread, so it can't be resumed this way.

Objects you pass aren't copied and edits to them can reach later requests, including automatic resumes, so give each user their own thread and objects.

If you use a tool runner or might resume by hand, set credentials and MCP servers on the thread or runner, not per call. With `thread.tool_runner()`, set MCP servers on the thread, and pass its request options again each time you call it. A tool runner sends tool results without an earlier call's arguments. Pass per-call values again after any failed call or a stream that ended early, or when you pass a resumption token or disable `resumption`.

With `resumption` enabled, the arguments of a call whose reply stopped early, credentials included, carry over to the resume unless you pass new ones or replace them with `thread.update()`. Use `thread.update()` with a tool runner too, because `set_messages_params()` doesn't replace them if you edit a value in place or give the thread's own value. The stopped call's `fallback_credit_token` doesn't carry over. New `extra_headers` replace all the earlier ones, `Authorization` included. The API rejects a resume that changes most request fields.

A tool runner that resumes a turn also runs the turn's earlier tool calls, which are not in the message it yields, even after a `break` (unless they were in the `deferred_tool_calls` of an earlier runner on the same thread when you left its loop early). To choose which calls run, finish the turn with `send()` instead, then answer its calls in `thread.messages` yourself.

If `send()` or `stream()` fails and `thread.messages` is longer than before the call, the thread kept your message. Call `send()` with no messages to try again, because sending the message again would repeat it. Otherwise, make the same call again. A retry can resend the whole history, so pass strings and lists, not open files, generators or paths that change.

After an automatic resume fails or you leave its stream, trying again starts the call over, so output is billed again and tools can run again. The thread keeps that call's container, and its `system` and `tools` if it created the thread. If the call started that container, use `thread.update()` before you try again to set `container` to `None`, or to just `{"skills": [...]}` if it has skills. If you gave the thread a resumption token and it didn't keep your message, pass the token again.

See [`examples/message_threads.py`](examples/message_threads.py).

## Resuming a turn automatically

`BetaAutoResumeMiddleware` finishes turns that stop early, so that one call returns the whole turn. When a response stops at `max_tokens`, the server timeout or `pause_turn`, the middleware sends another request that continues where the response stopped.

```py
from anthropic import Anthropic, BetaAutoResumeMiddleware

client = Anthropic(middleware=[BetaAutoResumeMiddleware(max_resumes=3)])
```

- `max_resumes` is the most times to resume one turn. `should_resume` is a function that decides each time, and can be async with an async client. Pass one or both. A turn that reaches the limit is returned as it is.
- To use other limits for one call, add another `BetaAutoResumeMiddleware` with `client.with_middleware()`. The last one added applies.
- To turn it off for one call, pass `resumption={"type": "disabled"}`.
- The API cannot resume most requests that have a small `max_tokens`, `stop_sequences`, an output format or a strict tool.
- `max_tokens` and `timeout` apply to each request, not to the whole turn.
- `usage` is the total of the turn. If more than one model served the turn, `usage` covers only the last one, and `usage.iterations` covers them all.
- If a request that resumes the turn fails, the call raises its error.
- If a block was cut off and the turn was not resumed, the block is in `incomplete_content`, not `content`.
- With `parse()` or `stream()`, `parsed_output` is `None` for an answer that is still cut off, unless a complete text block came before it.
- A [thread](#message-threads) resumes its turns within the same limits.
- Add it to `middleware` or `with_middleware()` directly. If you wrap it in another middleware, threads do not resume and tool runners ignore its limits.
- It does not apply to requests that set `thread` themselves, to `count_tokens()` or to batches. If one of these needs the `resumption-2026-10-08` beta, pass it in `betas`.
- It cannot be combined with `BetaRefusalFallbackMiddleware`. To handle refusals, use the `fallbacks` request param, where it is available. Fallbacks are not tried once a turn resumes. With auto-resume on, a fallback model starts the text again instead of continuing it, so text before a `fallback` block can be repeated after it. To avoid showing it twice, clear the reply's displayed text since the last tool result when that block arrives, and send the history back unchanged. `text_stream` does not include the block, so read the stream's events instead.

## MCP Helpers

This SDK provides helpers for integrating with [Model Context Protocol (MCP)](https://modelcontextprotocol.io/) servers. These helpers convert MCP types to Anthropic API types, reducing boilerplate when working with MCP tools, prompts, and resources.

> **Note:** The Claude API also supports an [`mcp_servers` parameter](https://docs.anthropic.com/en/docs/agents-and-tools/mcp) that lets Claude connect directly to remote MCP servers.
>
> - Use `mcp_servers` when you have remote servers accessible via URL and only need tool support.
> - Use the MCP helpers when you need local MCP servers, prompts, resources, or more control over the MCP connection.

> **Requires:** `pip install anthropic[mcp]` (Python 3.10+)

### Using MCP tools with tool_runner

```py
from anthropic import AsyncAnthropic
from anthropic.lib.tools.mcp import async_mcp_tool
from mcp import ClientSession
from mcp.client.stdio import stdio_client, StdioServerParameters

client = AsyncAnthropic()

async with stdio_client(StdioServerParameters(command="mcp-server")) as (read, write):
    async with ClientSession(read, write) as mcp_client:
        await mcp_client.initialize()

        tools_result = await mcp_client.list_tools()
        runner = client.beta.messages.tool_runner(
            model="claude-sonnet-5-6",
            max_tokens=1024,
            messages=[{"role": "user", "content": "Use the available tools"}],
            tools=[async_mcp_tool(t, mcp_client) for t in tools_result.tools],
        )
        async for message in runner:
            print(message)
```

> [!TIP]
> If you're using the sync client, replace `async_mcp_tool` with `mcp_tool`.

### Using MCP prompts

```py
from anthropic.lib.tools.mcp import mcp_message

prompt = await mcp_client.get_prompt(name="my-prompt")
response = await client.beta.messages.create(
    model="claude-sonnet-5-6",
    max_tokens=1024,
    messages=[mcp_message(m) for m in prompt.messages],
)
```

### Using MCP resources as content

```py
from anthropic.lib.tools.mcp import mcp_resource_to_content

resource = await mcp_client.read_resource(uri="file:///path/to/doc.txt")
response = await client.beta.messages.create(
    model="claude-sonnet-5-6",
    max_tokens=1024,
    messages=[{
        "role": "user",
        "content": [
            mcp_resource_to_content(resource),
            {"type": "text", "text": "Summarize this document"},
        ],
    }],
)
```

### Uploading MCP resources as files

```py
from anthropic.lib.tools.mcp import mcp_resource_to_file

resource = await mcp_client.read_resource(uri="file:///path/to/data.json")
uploaded = await client.files.upload(file=mcp_resource_to_file(resource))
```

### Error handling

The conversion functions raise `UnsupportedMCPValueError` if an MCP value cannot be converted to a format supported by the Claude API (e.g., unsupported content type like audio, unsupported MIME type).

# Self-Hosted Environment Runner

For running a managed agent's tools locally against a self-hosted environment, the SDK exposes three pieces:

- `client.beta.environments.work.worker(...)` — the full worker (an `EnvironmentWorker`): polls the
  environment for work and, for each session, sets up the workdir and skills, runs your tools, and keeps
  the work item alive until the session is done. `worker.handle_item(...)` does the same for one item
  you've already claimed. Async only.
- `client.beta.sessions.events.tool_runner(...)` — runs the matching tool for each call the session is
  waiting on, posts the result, and yields a `DispatchedToolCall`. Use it directly to observe each call.
  Async only. It sends no heartbeats for the work item; the worker does.
- `client.beta.environments.work.poller(...)` — polling only: claims work items and yields each one.
  Async only.

The standard `agent_toolset_20260401` implementations (`bash`, `read`, `write`, `edit`, `glob`,
`grep`) plus the workdir/skills `AgentToolContext` live in `anthropic.lib.tools.agent_toolset`.

The high-level worker is one object:

```python
import os
from anthropic import AsyncAnthropic
from anthropic.lib.tools import beta_async_tool
from anthropic.lib.tools.agent_toolset import beta_agent_toolset_20260401

client = AsyncAnthropic()


@beta_async_tool
async def deploy(target: str) -> str:
    ...


await client.beta.environments.work.worker(
    environment_id=os.environ["ANTHROPIC_ENVIRONMENT_ID"],
    environment_key=os.environ["ANTHROPIC_ENVIRONMENT_KEY"],
    workdir="/workspace",
    # A list, or a function of each session's `AgentToolContext`. Defaults to `beta_agent_toolset_20260401(env)`.
    tools=lambda env: [*beta_agent_toolset_20260401(env), deploy],
).run()  # loops until the task is cancelled
```

If you already hold a claimed work item — e.g. an `ant beta:worker poll --on-work` script handed one to a
fresh process — call `handle_item`. With no arguments it reads `ANTHROPIC_WORK_ID`,
`ANTHROPIC_ENVIRONMENT_ID`, `ANTHROPIC_SESSION_ID` and `ANTHROPIC_ENVIRONMENT_KEY`, which that command sets:

```python
await client.beta.environments.work.worker(workdir="/workspace", tools=tools).handle_item()
```

Pass the values explicitly when you have the objects in hand (e.g. you iterate the poller yourself, with
`auto_stop=False` because `handle_item` stops the item):

```python
await client.beta.environments.work.worker(workdir="/workspace", tools=tools).handle_item(
    work_id=work.id,
    environment_id=work.environment_id,
    session_id=work.data.id,
    environment_key=environment_key,
    work_secret=work.secret,
)
```

If you want to observe each tool call (or wire up the workdir / poller yourself), use the
session tool runner directly:

```python
from anthropic import AsyncAnthropic
from anthropic.lib.tools.agent_toolset import AgentToolContext, beta_agent_toolset_20260401

client = AsyncAnthropic()

async for work in client.beta.environments.work.poller(
    environment_id=..., environment_key=environment_key,
):
    if work.data.type != "session":
        continue
    # With `client` and `session`, `AgentToolContext` downloads the skills into `{workdir}/skills/`.
    session = await client.beta.sessions.retrieve(work.data.id)
    async with AgentToolContext(workdir="/workspace", client=client, session=session) as env:
        async for call in client.beta.sessions.events.tool_runner(
            work.data.id,
            tools=beta_agent_toolset_20260401(env),
            environment_key=environment_key,
        ):
            print(f"{call.name} -> {'error' if call.is_error else 'ok'}")
```

`beta_agent_toolset_20260401(env)` returns a plain `list[BetaAsyncFunctionTool]`. Filter or extend
it directly:

```python
from anthropic.lib.tools import beta_async_tool
from anthropic.lib.tools.agent_toolset import beta_read_tool, beta_agent_toolset_20260401

tools = [*beta_agent_toolset_20260401(env), deploy]
tools = [t for t in beta_agent_toolset_20260401(env) if t.name != "bash"]
```

> **Don't pass `bash` to the Messages tool runner.** `client.beta.messages.tool_runner(...)` does not
> call a tool's `close`, so it leaks a shell per run. Use the session tool runner or the worker, or drop
> `bash` as above.

> **Calls run one at a time by default.** Pass a higher `max_concurrent_calls` (`None` for no limit) to
> run the calls of different session threads concurrently. Your tools must then be safe to call
> concurrently.

> **Writing tools.** Keep async tools non-blocking: run blocking work with `anyio.to_thread.run_sync`,
> or write a sync tool (`@beta_tool`), which calls async code with `anyio.from_thread.run`. An interrupt
> or the 325 s limit can cancel a call, so shield what an async tool awaits to clean up.

The `bash` tool runs unrestricted commands on the host, so run the worker inside a container or other
isolation boundary you control. The file tools are confined to the workdir. `bash` does not inherit the
runner's `ANTHROPIC_*` variables; pass `AgentToolContext(env=...)` to set its environment.

See [`examples/managed-agents-self-hosted-sandbox-worker.py`](examples/managed-agents-self-hosted-sandbox-worker.py) for a complete example.
